<project_specification>
  <project_name>Canopy - Full Featured Project Management Application</project_name>

  <overview>
    Build a fully functional JIRA-like project management application with issues, sprints, Kanban boards, epics,
    dashboards, and powerful filtering. The application uses a serverless full-stack architecture with a React
    frontend, AWS Lambda backend, API Gateway, and DynamoDB for persistence.

    Canopy helps teams manage software projects with agile methodologies. Users can create projects, manage
    backlogs, plan sprints, track issues on Kanban boards, and visualize progress through dashboards and reports.
    The interface should feel professional and polished, with a distinctive forest-inspired color palette that
    avoids typical AI-generated aesthetics.

    ARCHITECTURE: This is a full-stack serverless application structured as a monorepo:
    - Shared: Zod schemas defining the API contract (source of truth for types)
    - Frontend: React SPA deployed to S3 + CloudFront
    - Backend: Lambda handlers behind API Gateway (HTTP API)
    - Database: DynamoDB with single-table design
    - Infrastructure: AWS CDK stack defining all resources
    The frontend uses VITE_API_URL env var to reach the API. Both frontend and backend
    import types from the shared/ package — contract mismatch is impossible at compile time.
  </overview>

  <technology_stack>
    <frontend_application>
      <framework>React 18 for component-based UI development</framework>
      <build_tool>Vite 6 for fast dev server and optimized static builds</build_tool>
      <styling>Tailwind CSS v4 for utility-first styling (using @tailwindcss/vite plugin)</styling>
      <routing>React Router v7 for client-side navigation</routing>
      <state_management>React Context + useReducer for complex state, React Query for server state</state_management>
    </frontend_application>
    <data_layer>
      <database>Amazon DynamoDB for structured data persistence (single-table design)</database>
      <api>AWS Lambda + API Gateway (HTTP API) for RESTful backend</api>
      <api_client>fetch-based API client with React Query for caching and optimistic updates</api_client>
      <search>Server-side DynamoDB query + GSI for filtering; client-side MiniSearch for instant search UX</search>
      <shared_contract>Zod schemas in shared/ package — single source of truth for request/response types</shared_contract>
      <note>Frontend uses VITE_API_URL env var to reach the API. Both frontend and backend import types from shared/.</note>
    </data_layer>
    <build_output>
      <frontend_build>npm run build in frontend/ produces dist/ folder</frontend_build>
      <backend_build>esbuild bundles Lambda handlers (handled by CDK)</backend_build>
      <infrastructure_build>cdk synth produces CloudFormation template</infrastructure_build>
      <note>Deployment handled via CI/CD: GHA runs cdk deploy + S3 sync</note>
    </build_output>
    <libraries>
      <dnd>@dnd-kit/core v6.3.1 + @dnd-kit/sortable for drag-and-drop Kanban boards</dnd>
      <charts>Recharts v3.5 for dashboard visualizations (burndown, velocity, pie charts)</charts>
      <dates>date-fns v4 for date handling and formatting</dates>
      <icons>Lucide React for consistent iconography</icons>
      <ids>uuid v11 for generating unique identifiers</ids>
      <markdown>React Markdown for rich text descriptions</markdown>
    </libraries>
  </technology_stack>

  <infrastructure>
    <cdk_stack>
      The application infrastructure is defined as an AWS CDK TypeScript stack.
      The agent MUST write this stack as part of the generated code.

      Required resources:
      - DynamoDB table (single-table design with GSIs for access patterns)
      - Lambda function (Node.js 20, bundled with esbuild)
      - API Gateway HTTP API (with CORS configured for the frontend origin)
      - S3 bucket for frontend static assets
      - CloudFront distribution for frontend (with SPA routing)
      - IAM roles with least-privilege policies

      Stack outputs (CfnOutput):
      - ApiUrl: The API Gateway endpoint URL
      - FrontendBucketName: S3 bucket for frontend
      - DistributionId: CloudFront distribution ID
      - DistributionDomain: CloudFront domain name
    </cdk_stack>

    <cdk_testing>
      Infrastructure tests are REQUIRED. Write in the infrastructure/test/ directory.

      Test types:
      1. Snapshot test: `cdk synth` output matches known-good template
      2. Assertion tests: Verify specific resource properties
         - DynamoDB table has correct key schema and GSIs
         - Lambda has correct runtime, memory, timeout settings
         - API Gateway has CORS configured correctly
         - IAM roles follow least-privilege
      3. Run tests with: `cd infrastructure && npm test`
      4. Validate synthesis with: `cd infrastructure && npx cdk synth`
    </cdk_testing>

    <dynamodb_design>
      Single-table design with composite keys:
      - PK: PROJ#{projectId} | ISSUE#{issueId} | SPRINT#{sprintId} | USER#{userId}
      - SK: METADATA | ISSUE#{issueId} | COMMENT#{commentId} | ACTIVITY#{timestamp}

      Global Secondary Indexes:
      - GSI1: For queries by project + status (PK=projectId, SK=status#sortOrder)
      - GSI2: For queries by assignee (PK=assigneeId, SK=updatedAt)
      - GSI3: For queries by sprint (PK=sprintId, SK=sortOrder)
    </dynamodb_design>
  </infrastructure>

  <api_contract>
    The API contract lives in the shared/ package and is the SINGLE SOURCE OF TRUTH for
    request/response types. Both frontend and backend import from shared/ — this makes
    contract mismatch impossible at compile time.

    Base URL: Provided via VITE_API_URL environment variable at build time.
    All endpoints return JSON. Errors use standard HTTP status codes.
    CORS: Allow origin from CloudFront domain.

    <shared_directory_structure>
      ```
      shared/
      ├── package.json              # { "name": "@canopy/shared", "main": "src/index.ts" }
      ├── tsconfig.json
      └── src/
          ├── schemas/
          │   ├── common.ts         # Shared enums, pagination, error responses
          │   ├── project.ts        # Project CRUD schemas
          │   ├── issue.ts          # Issue CRUD schemas
          │   ├── sprint.ts         # Sprint CRUD schemas
          │   ├── board.ts          # Board schemas
          │   ├── comment.ts        # Comment schemas
          │   ├── search.ts         # Search schemas
          │   └── index.ts          # Re-exports all schemas
          ├── types.ts              # z.infer<> types — NEVER manually written
          ├── endpoints.ts          # Route map: method, path, request/response schemas
          └── index.ts              # Re-exports everything
      ```
    </shared_directory_structure>

    <schema_definitions>
      Write these EXACT schemas in shared/src/schemas/. The agent must produce these files
      as the first coding step (Phase 1).

      ```typescript
      // shared/src/schemas/common.ts
      import { z } from 'zod';

      export const IssueType = z.enum(['Epic', 'Story', 'Bug', 'Task', 'Sub-task']);
      export const Priority = z.enum(['Highest', 'High', 'Medium', 'Low', 'Lowest']);
      export const SprintStatus = z.enum(['future', 'active', 'completed']);
      export const StatusCategory = z.enum(['todo', 'in_progress', 'done']);
      export const UserRole = z.enum(['admin', 'member', 'viewer']);

      export const PaginationSchema = z.object({
        page: z.number().int().min(1).default(1),
        limit: z.number().int().min(1).max(100).default(50),
        sortBy: z.string().optional(),
        sortOrder: z.enum(['asc', 'desc']).default('desc'),
      });

      export const PaginatedResponseSchema = <T extends z.ZodTypeAny>(itemSchema: T) =>
        z.object({
          items: z.array(itemSchema),
          total: z.number(),
          page: z.number(),
          limit: z.number(),
          hasMore: z.boolean(),
        });

      export const ErrorResponseSchema = z.object({
        error: z.object({
          code: z.string(),
          message: z.string(),
          details: z.record(z.unknown()).optional(),
        }),
      });

      export const TimestampFields = z.object({
        createdAt: z.string().datetime(),
        updatedAt: z.string().datetime(),
      });
      ```

      ```typescript
      // shared/src/schemas/project.ts
      import { z } from 'zod';
      import { TimestampFields } from './common';

      export const CreateProjectSchema = z.object({
        name: z.string().min(1).max(100),
        key: z.string().min(2).max(10).regex(/^[A-Z]+$/, 'Must be uppercase letters'),
        description: z.string().optional(),
        leadUserId: z.string().uuid().optional(),
        defaultAssigneeId: z.string().uuid().optional(),
        color: z.string().regex(/^#[0-9A-Fa-f]{6}$/).optional(),
        icon: z.string().optional(),
      });

      export const UpdateProjectSchema = CreateProjectSchema.partial();

      export const ProjectSchema = CreateProjectSchema.extend({
        id: z.string().uuid(),
        issueCounter: z.number().int().default(0),
        isArchived: z.boolean().default(false),
        settings: z.record(z.unknown()).default({}),
      }).merge(TimestampFields);
      ```

      ```typescript
      // shared/src/schemas/issue.ts
      import { z } from 'zod';
      import { IssueType, Priority, TimestampFields } from './common';

      export const CreateIssueSchema = z.object({
        projectId: z.string().uuid(),
        type: IssueType,
        summary: z.string().min(1).max(255),
        description: z.string().optional(),
        priority: Priority.default('Medium'),
        assigneeId: z.string().uuid().optional(),
        epicId: z.string().uuid().optional(),
        parentId: z.string().uuid().optional(),
        sprintId: z.string().uuid().optional(),
        storyPoints: z.number().min(0.5).max(100).optional(),
        labels: z.array(z.string()).default([]),
        components: z.array(z.string()).default([]),
        dueDate: z.string().datetime().optional(),
        timeEstimate: z.number().int().min(0).optional(),
      });

      export const UpdateIssueSchema = CreateIssueSchema.partial().extend({
        status: z.string().optional(),
        sortOrder: z.number().optional(),
        resolvedAt: z.string().datetime().optional(),
        timeSpent: z.number().int().min(0).optional(),
      });

      export const IssueSchema = CreateIssueSchema.extend({
        id: z.string().uuid(),
        key: z.string(), // e.g. "CAN-123"
        status: z.string().default('todo'),
        reporterId: z.string().uuid(),
        sortOrder: z.number().default(0),
        resolvedAt: z.string().datetime().optional(),
        timeSpent: z.number().int().default(0),
      }).merge(TimestampFields);

      export const BulkUpdateIssuesSchema = z.object({
        issueIds: z.array(z.string().uuid()).min(1),
        update: UpdateIssueSchema,
      });
      ```

      ```typescript
      // shared/src/schemas/sprint.ts
      import { z } from 'zod';
      import { SprintStatus, TimestampFields } from './common';

      export const CreateSprintSchema = z.object({
        projectId: z.string().uuid(),
        name: z.string().min(1).max(100),
        goal: z.string().optional(),
        startDate: z.string().datetime().optional(),
        endDate: z.string().datetime().optional(),
      });

      export const UpdateSprintSchema = CreateSprintSchema.partial().extend({
        status: SprintStatus.optional(),
      });

      export const SprintSchema = CreateSprintSchema.extend({
        id: z.string().uuid(),
        status: SprintStatus.default('future'),
        completedAt: z.string().datetime().optional(),
        velocity: z.number().default(0),
      }).merge(TimestampFields);
      ```

      ```typescript
      // shared/src/schemas/board.ts
      import { z } from 'zod';
      import { StatusCategory, TimestampFields } from './common';

      export const BoardColumnSchema = z.object({
        id: z.string().uuid(),
        name: z.string().min(1),
        statusCategory: StatusCategory,
        sortOrder: z.number(),
        wipLimit: z.number().int().min(0).optional(),
        color: z.string().optional(),
      });

      export const BoardSchema = z.object({
        id: z.string().uuid(),
        projectId: z.string().uuid(),
        name: z.string().default('Board'),
        columns: z.array(BoardColumnSchema),
        filterQuery: z.string().optional(),
        swimlaneBy: z.enum(['none', 'assignee', 'epic', 'priority']).default('none'),
      }).merge(TimestampFields);

      export const UpdateBoardSchema = z.object({
        name: z.string().optional(),
        columns: z.array(BoardColumnSchema).optional(),
        filterQuery: z.string().optional(),
        swimlaneBy: z.enum(['none', 'assignee', 'epic', 'priority']).optional(),
      });
      ```

      ```typescript
      // shared/src/schemas/comment.ts
      import { z } from 'zod';
      import { TimestampFields } from './common';

      export const CreateCommentSchema = z.object({
        issueId: z.string().uuid(),
        body: z.string().min(1),
      });

      export const CommentSchema = CreateCommentSchema.extend({
        id: z.string().uuid(),
        authorId: z.string().uuid(),
        isEdited: z.boolean().default(false),
      }).merge(TimestampFields);
      ```

      ```typescript
      // shared/src/schemas/search.ts
      import { z } from 'zod';
      import { IssueSchema } from './issue';
      import { ProjectSchema } from './project';

      export const SearchQuerySchema = z.object({
        q: z.string().min(1),
        projectId: z.string().uuid().optional(),
        type: z.enum(['issues', 'projects', 'all']).default('all'),
        limit: z.number().int().min(1).max(50).default(20),
      });

      export const SearchResultSchema = z.object({
        issues: z.array(IssueSchema).default([]),
        projects: z.array(ProjectSchema).default([]),
        total: z.number(),
      });
      ```
    </schema_definitions>

    <types_file>
      ```typescript
      // shared/src/types.ts — ALL types derived from Zod schemas, NEVER manually defined
      import { z } from 'zod';
      import * as schemas from './schemas';

      // Common
      export type IssueType = z.infer<typeof schemas.IssueType>;
      export type Priority = z.infer<typeof schemas.Priority>;
      export type SprintStatus = z.infer<typeof schemas.SprintStatus>;
      export type StatusCategory = z.infer<typeof schemas.StatusCategory>;
      export type Pagination = z.infer<typeof schemas.PaginationSchema>;
      export type ErrorResponse = z.infer<typeof schemas.ErrorResponseSchema>;

      // Project
      export type CreateProject = z.infer<typeof schemas.CreateProjectSchema>;
      export type UpdateProject = z.infer<typeof schemas.UpdateProjectSchema>;
      export type Project = z.infer<typeof schemas.ProjectSchema>;

      // Issue
      export type CreateIssue = z.infer<typeof schemas.CreateIssueSchema>;
      export type UpdateIssue = z.infer<typeof schemas.UpdateIssueSchema>;
      export type Issue = z.infer<typeof schemas.IssueSchema>;
      export type BulkUpdateIssues = z.infer<typeof schemas.BulkUpdateIssuesSchema>;

      // Sprint
      export type CreateSprint = z.infer<typeof schemas.CreateSprintSchema>;
      export type UpdateSprint = z.infer<typeof schemas.UpdateSprintSchema>;
      export type Sprint = z.infer<typeof schemas.SprintSchema>;

      // Board
      export type BoardColumn = z.infer<typeof schemas.BoardColumnSchema>;
      export type Board = z.infer<typeof schemas.BoardSchema>;
      export type UpdateBoard = z.infer<typeof schemas.UpdateBoardSchema>;

      // Comment
      export type CreateComment = z.infer<typeof schemas.CreateCommentSchema>;
      export type Comment = z.infer<typeof schemas.CommentSchema>;

      // Search
      export type SearchQuery = z.infer<typeof schemas.SearchQuerySchema>;
      export type SearchResult = z.infer<typeof schemas.SearchResultSchema>;
      ```
    </types_file>

    <endpoint_route_map>
      ```typescript
      // shared/src/endpoints.ts — ties routes to request/response schemas
      import { z } from 'zod';
      import {
        CreateProjectSchema, UpdateProjectSchema, ProjectSchema,
        CreateIssueSchema, UpdateIssueSchema, IssueSchema, BulkUpdateIssuesSchema,
        CreateSprintSchema, UpdateSprintSchema, SprintSchema,
        BoardSchema, UpdateBoardSchema,
        CreateCommentSchema, CommentSchema,
        SearchQuerySchema, SearchResultSchema,
        PaginationSchema,
      } from './schemas';

      export const endpoints = {
        // Projects
        createProject:  { method: 'POST',   path: '/projects',              body: CreateProjectSchema,  response: ProjectSchema },
        listProjects:   { method: 'GET',    path: '/projects',              query: PaginationSchema,    response: z.array(ProjectSchema) },
        getProject:     { method: 'GET',    path: '/projects/:id',          response: ProjectSchema },
        updateProject:  { method: 'PUT',    path: '/projects/:id',          body: UpdateProjectSchema,  response: ProjectSchema },
        deleteProject:  { method: 'DELETE', path: '/projects/:id',          response: z.object({ success: z.boolean() }) },

        // Issues
        createIssue:    { method: 'POST',   path: '/projects/:id/issues',   body: CreateIssueSchema,    response: IssueSchema },
        listIssues:     { method: 'GET',    path: '/projects/:id/issues',   query: PaginationSchema,    response: z.array(IssueSchema) },
        getIssue:       { method: 'GET',    path: '/issues/:id',            response: IssueSchema },
        updateIssue:    { method: 'PUT',    path: '/issues/:id',            body: UpdateIssueSchema,    response: IssueSchema },
        deleteIssue:    { method: 'DELETE', path: '/issues/:id',            response: z.object({ success: z.boolean() }) },
        bulkUpdate:     { method: 'PUT',    path: '/issues/bulk',           body: BulkUpdateIssuesSchema, response: z.array(IssueSchema) },

        // Comments
        addComment:     { method: 'POST',   path: '/issues/:id/comments',   body: CreateCommentSchema,  response: CommentSchema },

        // Sprints
        createSprint:   { method: 'POST',   path: '/projects/:id/sprints',  body: CreateSprintSchema,   response: SprintSchema },
        listSprints:    { method: 'GET',    path: '/projects/:id/sprints',  response: z.array(SprintSchema) },
        updateSprint:   { method: 'PUT',    path: '/sprints/:id',           body: UpdateSprintSchema,   response: SprintSchema },

        // Boards
        getBoard:       { method: 'GET',    path: '/projects/:id/board',    response: BoardSchema },
        updateBoard:    { method: 'PUT',    path: '/boards/:id',            body: UpdateBoardSchema,    response: BoardSchema },

        // Search
        search:         { method: 'GET',    path: '/search',                query: SearchQuerySchema,   response: SearchResultSchema },
      } as const;
      ```
    </endpoint_route_map>
  </api_contract>

  <prerequisites>
    <environment_setup>
      - Node.js 20+ installed for development
      - pnpm or npm for package management
      - Modern browser (Chrome, Firefox, Safari, Edge)
    </environment_setup>
    <build_configuration>
      - Vite configured for static build output
      - Tailwind CSS v4 with @tailwindcss/vite plugin
      - React Router configured for client-side routing
      - Build output optimized for CDN delivery (code splitting, minification)
      - Source maps for debugging (optional in production)
    </build_configuration>
  </prerequisites>

  <core_data_entities>
    NOTE: The canonical type definitions for these entities are the Zod schemas in
    shared/src/schemas/. The descriptions below provide human-readable context.
    When writing code, ALWAYS import types from @canopy/shared — never redefine them.

    <projects>
      See shared/src/schemas/project.ts for Zod schemas (CreateProjectSchema, UpdateProjectSchema, ProjectSchema).
      - id: string (uuid)
      - key: string (unique project key like "CAN", "PROJ", max 10 chars uppercase)
      - name: string (required, max 100 characters)
      - description: string (optional, markdown supported)
      - leadUserId: string (project lead)
      - defaultAssigneeId: string (optional, auto-assign new issues)
      - issueCounter: number (for generating issue keys like CAN-123)
      - createdAt: Date
      - updatedAt: Date
      - color: string (hex color for visual identification)
      - icon: string (emoji or icon name)
      - isArchived: boolean
      - settings: object (workflow customization, permissions)
    </projects>

    <issues>
      See shared/src/schemas/issue.ts for Zod schemas (CreateIssueSchema, UpdateIssueSchema, IssueSchema, BulkUpdateIssuesSchema).
      - id: string (uuid)
      - projectId: string (required, references project)
      - key: string (generated, e.g., "CAN-123")
      - type: enum (Story, Bug, Task, Epic, Sub-task) — see IssueType in common.ts
      - status: string (references board column, e.g., "todo", "in-progress", "done")
      - summary: string (required, max 255 characters, the issue title)
      - description: string (optional, markdown supported, rich text)
      - priority: enum (Highest, High, Medium, Low, Lowest) — see Priority in common.ts
      - reporterId: string (who created the issue)
      - assigneeId: string (optional, who is working on it)
      - epicId: string (optional, parent epic for Stories/Tasks/Bugs)
      - parentId: string (optional, parent issue for Sub-tasks)
      - sprintId: string (optional, which sprint the issue is in)
      - storyPoints: number (optional, for estimation, 0.5-100)
      - labels: string[] (array of label IDs)
      - components: string[] (array of component IDs)
      - dueDate: Date (optional)
      - createdAt: Date
      - updatedAt: Date
      - resolvedAt: Date (optional, when marked done)
      - sortOrder: number (for manual ordering within columns/backlog)
      - timeEstimate: number (minutes, optional)
      - timeSpent: number (minutes, optional, logged work)
    </issues>

    <sprints>
      See shared/src/schemas/sprint.ts for Zod schemas (CreateSprintSchema, UpdateSprintSchema, SprintSchema).
      - id: string (uuid)
      - projectId: string (required)
      - name: string (required, e.g., "Sprint 1", "Sprint 23")
      - goal: string (optional, sprint objective)
      - startDate: Date (optional, when sprint starts)
      - endDate: Date (optional, when sprint ends)
      - status: enum (future, active, completed) — see SprintStatus in common.ts
      - createdAt: Date
      - completedAt: Date (optional)
      - velocity: number (calculated story points completed)
    </sprints>

    <boards>
      See shared/src/schemas/board.ts for Zod schemas (BoardSchema, BoardColumnSchema, UpdateBoardSchema).
      - id: string (uuid)
      - projectId: string (required)
      - name: string (default "Board", can have multiple boards per project)
      - columns: array of column objects:
        * id: string
        * name: string (e.g., "To Do", "In Progress", "Done")
        * statusCategory: enum (todo, in_progress, done) — see StatusCategory in common.ts
        * sortOrder: number
        * wipLimit: number (optional, work-in-progress limit)
        * color: string (optional, column header color)
      - filterQuery: string (optional, JQL-like filter for board)
      - swimlaneBy: enum (none, assignee, epic, priority)
    </boards>

    <users>
      - id: string (uuid)
      - name: string (required, display name)
      - email: string (required, for identification)
      - avatarUrl: string (optional, or use initials)
      - color: string (avatar background color)
      - role: enum (admin, member, viewer)
      - createdAt: Date
      - settings: object (theme preference, notification settings)
    </users>

    <labels>
      - id: string (uuid)
      - projectId: string (required)
      - name: string (required, e.g., "frontend", "urgent", "tech-debt")
      - color: string (hex color)
      - description: string (optional)
    </labels>

    <components>
      - id: string (uuid)
      - projectId: string (required)
      - name: string (required, e.g., "API", "UI", "Database")
      - description: string (optional)
      - leadUserId: string (optional, component owner)
    </components>

    <comments>
      See shared/src/schemas/comment.ts for Zod schemas (CreateCommentSchema, CommentSchema).
      - id: string (uuid)
      - issueId: string (required)
      - authorId: string (required)
      - body: string (required, markdown supported)
      - createdAt: Date
      - updatedAt: Date
      - isEdited: boolean
    </comments>

    <activity_log>
      - id: string (uuid)
      - issueId: string (required)
      - userId: string (who performed action)
      - action: string (e.g., "status_changed", "assigned", "comment_added")
      - field: string (optional, which field changed)
      - fromValue: string (optional, previous value)
      - toValue: string (optional, new value)
      - timestamp: Date
    </activity_log>

    <filters>
      - id: string (uuid)
      - projectId: string (optional, null for global filters)
      - name: string (required)
      - query: string (JQL-like query string)
      - ownerId: string (who created it)
      - isShared: boolean (visible to all users)
      - isFavorite: boolean
      - createdAt: Date
    </filters>

    <custom_fields>
      - id: string (uuid)
      - projectId: string (required)
      - name: string (required)
      - type: enum (text, number, date, select, multiselect, user)
      - options: string[] (for select/multiselect types)
      - isRequired: boolean
      - sortOrder: number
    </custom_fields>
  </core_data_entities>

  <pages_and_interfaces>
    <global_layout>
      <top_navigation>
        - Height: 56px fixed header
        - Left side elements:
          * App logo/icon "Canopy" with leaf icon (links to home)
          * Global search input (Cmd+K to focus) with icon
        - Center elements:
          * Project selector dropdown (shows current project, quick switch)
          * Create button "+ Create" (primary action, opens issue create modal)
        - Right side elements:
          * Filter/saved searches icon
          * Notifications bell (future feature placeholder)
          * User avatar dropdown (profile, settings, theme toggle, logout)
        - Background: primary forest green (#1B4332) with white text
        - Sticky on scroll
      </top_navigation>

      <sidebar>
        - Width: 240px, collapsible to 60px (icons only)
        - Toggle with Cmd+[ or hamburger icon
        - Sections for current project:
          * Planning section header
            - Roadmap (timeline view)
            - Backlog (prioritized list)
            - Active Sprints (current work)
          * Board section header
            - Board (Kanban view)
          * Reports section header
            - Burndown Chart
            - Velocity Chart
            - Sprint Report
          * Project section header
            - Project Settings
            - Components
            - Labels
        - Bottom section:
          * All Projects link
          * Create Project button
          * Collapse sidebar toggle
        - Active item has accent background (#D4A373 at 20% opacity)
        - Hover state on items
        - Icons use Lucide React, 20x20px
        - Smooth collapse animation (200ms)
      </sidebar>

      <main_content>
        - Fills remaining space (fluid width)
        - Scrollable independently
        - Padding: 24px
        - Max content width: 1400px (centered on large screens)
        - Background: warm off-white (#FAF9F6)
      </main_content>
    </global_layout>

    <home_dashboard>
      - Landing page when no project selected
      - Shows:
        * Recent projects (cards with name, key, issue count)
        * Assigned to me (issues across all projects)
        * Recent activity feed
        * Quick stats (total issues, open, resolved this week)
      - "Create Project" prominent CTA if no projects exist
      - Welcome message for first-time users
    </home_dashboard>

    <project_selector>
      - Dropdown in header
      - Search input at top to filter projects
      - Shows: project icon, name, key
      - Recently viewed projects first
      - "View all projects" link at bottom
      - "Create new project" option
      - Keyboard navigation (arrow keys + Enter)
    </project_selector>

    <backlog_view>
      <header>
        - View title: "Backlog"
        - Sprint planning button (opens sprint planning mode)
        - Filter input (quick filter by text)
        - Create issue button (inline or modal)
        - Group by dropdown (None, Epic, Assignee, Priority)
        - Bulk actions when items selected
      </header>

      <sprint_sections>
        - Active/Future sprints shown at top as collapsible sections
        - Each sprint section shows:
          * Sprint name (editable inline)
          * Date range (start - end)
          * Story points: X of Y completed
          * Issue count
          * "Start Sprint" / "Complete Sprint" actions
          * Collapse/expand toggle
        - Issues within sprint are draggable
        - Drop zone highlights when dragging
      </sprint_sections>

      <backlog_section>
        - "Backlog" header with issue count
        - Story points total
        - All unscheduled issues
        - Drag issues up/down to prioritize
        - Drag issues into sprint sections to plan
        - Right-click context menu on issues
      </backlog_section>

      <issue_row>
        - Height: 40px minimum
        - Checkbox for bulk select (on hover or always visible)
        - Issue type icon (colored by type)
        - Issue key (e.g., "CAN-123", clickable to open detail)
        - Summary text (truncated with ellipsis)
        - Story points badge (if set)
        - Priority icon (arrow up/down, colored)
        - Labels (colored pills, max 2 visible + "+N more")
        - Assignee avatar (small, 24px)
        - Due date (if set, colored if overdue)
        - Drag handle (6 dots, appears on hover)
        - Hover: subtle background change
        - Selected: accent color left border
      </issue_row>

      <empty_state>
        - "Your backlog is empty"
        - "Create your first issue to get started"
        - Create issue button
        - Illustration (simple, minimal)
      </empty_state>
    </backlog_view>

    <board_view>
      <header>
        - View title: "Board" (or custom board name)
        - Active sprint selector (if multiple sprints)
        - Quick filter input
        - Filter dropdown (Assignee, Type, Priority, Label)
        - Swimlane toggle (None, Assignee, Epic)
        - Board settings (gear icon)
        - Fullscreen toggle
      </header>

      <kanban_board>
        - Horizontal scrolling container for columns
        - Column width: 300px fixed
        - Column gap: 16px
        - Each column:
          * Header with name and issue count
          * WIP limit indicator (if set, red when exceeded)
          * Add issue button (+ icon in header)
          * Scrollable issue card container
          * Drop zone styling when dragging over
        - Default columns: "To Do", "In Progress", "In Review", "Done"
        - Configurable columns per board
      </kanban_board>

      <issue_card>
        - Width: fills column (300px - padding)
        - Padding: 12px
        - Background: white
        - Border radius: 8px
        - Shadow: subtle (0 1px 3px rgba(0,0,0,0.1))
        - Content:
          * Issue type icon + Issue key (small, gray text)
          * Summary (2 lines max, truncate)
          * Story points badge (bottom left, if set)
          * Labels (small colored dots or pills, max 3)
          * Bottom row: assignee avatar + due date/flags
        - Hover: lift effect (shadow increase)
        - Dragging: elevated shadow, slight rotation
        - Click: opens issue detail panel
        - Keyboard: Enter to open, Space to select
      </issue_card>

      <swimlanes>
        - Horizontal dividers grouping cards
        - Swimlane header: grouping value (user name, epic name)
        - Collapse/expand individual swimlanes
        - "Unassigned" / "No Epic" section
        - Swimlane issue count
      </swimlanes>

      <column_actions>
        - Add issue at top or bottom
        - Edit column name (click to edit)
        - Set WIP limit
        - Clear done items (archive)
        - Delete column (with confirmation)
      </column_actions>
    </board_view>

    <issue_detail_panel>
      <layout>
        - Slide-in panel from right (width: 680px)
        - OR modal overlay for smaller screens
        - Header with close button (X) and breadcrumb
        - Scrollable content area
        - Sticky action bar at bottom (optional)
      </layout>

      <header>
        - Issue type icon (with dropdown to change type)
        - Issue key "CAN-123" (clickable to copy link)
        - Actions: Watch, Share, More (dropdown: move, clone, delete)
        - Close button
      </header>

      <main_content>
        - Summary field (large, editable, auto-focus on new)
        - Status dropdown (with transition animation)
        - Description field:
          * Markdown editor with preview toggle
          * Toolbar: bold, italic, code, link, list, image
          * Placeholder: "Add a description..."
          * Auto-save on blur
        - Child issues section (for Epics):
          * List of linked stories/tasks/bugs
          * Progress bar (X of Y done)
          * "Link issue" button
        - Sub-tasks section (for Stories/Tasks/Bugs):
          * Inline sub-task list
          * Checkbox to complete
          * "Add sub-task" input
          * Progress indicator
        - Activity section:
          * Tabs: All, Comments, History
          * Comment input with markdown support
          * Activity feed (newest first or oldest first toggle)
          * @ mentions with user autocomplete
      </main_content>

      <detail_sidebar>
        - Width: 200px, right side of panel
        - Fields (each with label and value):
          * Assignee (avatar + name, dropdown to change)
          * Reporter (avatar + name, usually read-only)
          * Priority (icon + text, dropdown)
          * Labels (pills, multi-select dropdown)
          * Sprint (dropdown to move between sprints)
          * Epic (dropdown to link/unlink)
          * Story Points (number input)
          * Due Date (date picker)
          * Components (multi-select)
          * Time Tracking:
            - Estimate (e.g., "2h", "1d")
            - Time Spent (e.g., "3h 30m")
            - Log work button
        - Custom fields section (if any defined)
        - Created/Updated timestamps at bottom
      </detail_sidebar>

      <keyboard_shortcuts>
        - Escape: close panel
        - E: edit summary
        - M: assign to me
        - A: open assignee dropdown
        - L: open labels dropdown
        - P: open priority dropdown
        - C: focus comment input
      </keyboard_shortcuts>
    </issue_detail_panel>

    <create_issue_modal>
      - Modal overlay (500px width)
      - Form fields:
        * Project selector (if not in project context)
        * Issue type dropdown (Story, Bug, Task, Sub-task)
        * Summary input (required, auto-focus)
        * Description (markdown editor, collapsible)
        * Assignee dropdown
        * Priority dropdown (default: Medium)
        * Labels multi-select
        * Sprint dropdown
        * Epic dropdown (for linking)
        * Story points input
        * Due date picker
      - Actions:
        * "Create" button (primary)
        * "Create another" checkbox
        * Cancel button
      - Keyboard: Cmd+Enter to submit
      - Validation: Summary required, show inline errors
    </create_issue_modal>

    <sprint_planning_view>
      <layout>
        - Split view: left = backlog, right = sprint
        - Resizable divider
        - Or tabbed view on smaller screens
      </layout>

      <sprint_selector>
        - Dropdown to select which sprint to plan
        - "Create Sprint" button
        - Sprint details: name, dates, goal
        - Edit sprint inline
      </sprint_selector>

      <planning_actions>
        - Capacity planning (story points available)
        - Auto-assign based on component ownership
        - Filter backlog by epic, label, etc.
        - Drag issues from backlog to sprint
        - Bulk add selected issues
      </planning_actions>

      <sprint_commitment>
        - Story points committed vs capacity
        - Issue count in sprint
        - Warning if over capacity
        - "Start Sprint" button (sets status to active)
      </sprint_commitment>
    </sprint_planning_view>

    <roadmap_view>
      <timeline_display>
        - Horizontal timeline (weeks/months)
        - Epics as horizontal bars
        - Bar length = epic duration (start to due date)
        - Bar color = epic status or custom color
        - Drag bars to adjust dates
        - Resize bar ends to change duration
      </timeline_display>

      <epic_list>
        - Left sidebar showing all epics
        - Expand epic to see child issues
        - Progress bar for each epic
        - Create epic button
        - Filter epics
      </epic_list>

      <timeline_controls>
        - Zoom: day, week, month, quarter
        - Scroll to today button
        - Date range picker
        - Show/hide completed
      </timeline_controls>

      <dependencies>
        - Draw dependency lines between epics (future feature)
        - Visual indicator if dependency conflict
      </dependencies>
    </roadmap_view>

    <reports_dashboard>
      <burndown_chart>
        - X-axis: sprint days
        - Y-axis: story points remaining
        - Ideal line (gray dashed)
        - Actual line (accent color)
        - Scope changes indicated
        - Hover for daily details
        - Sprint selector dropdown
      </burndown_chart>

      <velocity_chart>
        - Bar chart of last 5-10 sprints
        - Committed vs completed story points
        - Average velocity line
        - Click bar to view sprint details
      </velocity_chart>

      <sprint_report>
        - Sprint summary stats
        - Completed issues list
        - Not completed issues (carried over)
        - Added during sprint
        - Removed during sprint
        - Commitment accuracy percentage
      </sprint_report>

      <cumulative_flow>
        - Area chart showing status over time
        - Stacked by status category
        - Shows bottlenecks visually
        - Date range selector
      </cumulative_flow>

      <pie_charts>
        - Issues by type
        - Issues by priority
        - Issues by assignee
        - Issues by label
        - Click slice to filter board
      </pie_charts>
    </reports_dashboard>

    <project_settings>
      <general_settings>
        - Project name and key (key not editable after creation)
        - Project description
        - Project lead
        - Default assignee
        - Project icon/avatar
        - Project color
      </general_settings>

      <issue_types>
        - Enable/disable issue types for project
        - Custom issue types (future)
        - Default type for new issues
      </issue_types>

      <workflow_settings>
        - Board columns configuration
        - Status mapping
        - Transitions (which status can go to which)
        - Auto-assign rules (future)
      </workflow_settings>

      <labels_management>
        - List all project labels
        - Create new label (name + color)
        - Edit label
        - Delete label (with impact warning)
      </labels_management>

      <components_management>
        - List all components
        - Create component (name, description, lead)
        - Edit component
        - Delete component
      </components_management>

      <custom_fields>
        - List custom fields
        - Create field (name, type, options)
        - Edit field
        - Delete field (with impact warning)
        - Reorder fields
      </custom_fields>

      <danger_zone>
        - Archive project (reversible)
        - Delete project (requires confirmation, irreversible)
        - Export project data (JSON)
      </danger_zone>
    </project_settings>

    <global_search>
      <search_modal>
        - Cmd+K to open
        - Large search input with icon
        - Search as you type (debounced 200ms)
        - Results grouped: Issues, Projects, People
      </search_modal>

      <search_results>
        - Issue results show: type icon, key, summary, project
        - Project results show: icon, name, key
        - User results show: avatar, name
        - Highlight matched text
        - Keyboard navigation
        - Enter to select, Escape to close
      </search_results>

      <advanced_search>
        - JQL-like query input
        - Syntax help tooltip
        - Save as filter
        - Recent searches
      </advanced_search>

      <filter_syntax>
        - project = "CAN" (project key)
        - type = Bug (issue type)
        - status = "In Progress" (status name)
        - priority = High (priority level)
        - assignee = "John" (user name)
        - assignee = EMPTY (unassigned)
        - sprint = "Sprint 1" (sprint name)
        - sprint = ACTIVE (current sprint)
        - epic = "CAN-10" (epic issue key)
        - labels = "frontend" (label name)
        - text ~ "search term" (full-text search)
        - created >= -7d (relative dates)
        - due < 2024-01-15 (absolute dates)
        - storyPoints > 5 (numeric comparison)
        - AND, OR, NOT operators
        - Parentheses for grouping
        - ORDER BY field ASC/DESC
      </filter_syntax>
    </global_search>

    <user_profile_settings>
      <profile_section>
        - Avatar upload or initial selection
        - Display name
        - Email (identifier)
        - Avatar background color
      </profile_section>

      <preferences>
        - Theme: Light / Dark / System
        - Default project (auto-select on login)
        - Sidebar collapsed by default
        - Issue detail: panel or modal
        - Date format preference
        - Notifications (future)
      </preferences>

      <data_management>
        - Export all data (JSON backup)
        - Import data (restore from backup)
        - Clear all data (reset app)
      </data_management>
    </user_profile_settings>

    <keyboard_shortcuts_reference>
      - Global:
        * Cmd+K: Global search
        * Cmd+[: Toggle sidebar
        * C: Create issue (when not in input)
        * /: Focus filter input
      - Navigation:
        * G then B: Go to Board
        * G then L: Go to Backlog
        * G then R: Go to Roadmap
        * G then S: Go to Settings
      - Board:
        * Arrow keys: Navigate cards
        * Enter: Open issue detail
        * Space: Select card
        * M: Assign to me
        * T: Change type
        * P: Change priority
      - Issue detail:
        * Escape: Close panel
        * E: Edit summary
        * A: Change assignee
        * L: Change labels
        * C: Add comment
        * Cmd+Enter: Save and close
      - Displayed in modal via ? key
    </keyboard_shortcuts_reference>
  </pages_and_interfaces>

  <core_functionality>
    <issue_management>
      - Create issue: modal or inline quick create
      - Edit issue: inline editing in detail panel
      - Delete issue: with confirmation, option to archive instead
      - Clone issue: duplicate with new key
      - Move issue: change project (updates key prefix)
      - Link issues: parent-child (epic-story, story-subtask)
      - Watch issue: track changes (local notification)
      - Share issue: copy link to clipboard
      - Bulk operations: multi-select and batch update
        * Change assignee
        * Change priority
        * Add/remove labels
        * Move to sprint
        * Delete selected
    </issue_management>

    <sprint_management>
      - Create sprint: name, goal, optional dates
      - Edit sprint: update name, goal, dates
      - Start sprint: activate sprint, set start date
      - Complete sprint: move incomplete to backlog or next sprint
      - Delete sprint: moves all issues to backlog
      - Sprint velocity: auto-calculated on completion
      - Sprint planning: drag issues into sprint
      - Sprint reports: burndown, completion stats
    </sprint_management>

    <board_management>
      - Drag and drop cards between columns
      - Drag to reorder within column
      - Column WIP limits with visual warning
      - Quick filters: assignee, type, priority
      - Swimlanes: group by assignee, epic, or priority
      - Multiple boards per project (future)
      - Board filter: show only sprint or all project issues
    </board_management>

    <backlog_management>
      - Drag to reorder (priority)
      - Drag into sprints (planning)
      - Grouping: by epic, assignee, priority
      - Filtering: quick text search, advanced filter
      - Bulk selection and actions
      - Story point totals
      - Sprint sections with capacity
    </backlog_management>

    <epic_management>
      - Create epic: special issue type
      - Link issues to epic: from issue detail or bulk
      - Epic progress: calculated from child issues
      - Epic timeline: roadmap view
      - Epic color: for visual identification
      - Epic summary panel: aggregate stats
    </epic_management>

    <filtering_and_search>
      - Quick filter: text search in current view
      - JQL-like query language
      - Save filters for reuse
      - Share filters (exportable)
      - Recent searches history
      - Full-text search using MiniSearch
      - Search across: summary, description, comments
      - Filter by: project, type, status, priority, assignee, labels, etc.
    </filtering_and_search>

    <data_persistence>
      - All data stored in DynamoDB via Lambda API
      - React Query for caching, optimistic updates, and background refetching
      - Automatic saving (no save button) — mutations fire API calls
      - Export: JSON backup of all data via API
      - Import: restore from JSON backup via API
    </data_persistence>

    <time_tracking>
      - Estimate: set time estimate on issues
      - Log work: record time spent
      - Time format: "2h 30m", "1d", "3h"
      - Time rollup: total time on epic from children
      - Remaining estimate: calculated
      - Time report: per issue, per sprint, per user
    </time_tracking>

    <activity_logging>
      - Track all changes to issues
      - Activity types: created, updated, commented, status changed, etc.
      - Show in issue detail activity tab
      - Activity feed on dashboard
      - No external logging (local only)
    </activity_logging>

    <import_export>
      - Export project to JSON
      - Export all data to JSON
      - Import project from JSON
      - Import from CSV (basic format)
      - Data portability for backup
      - Clear all data option
    </import_export>
  </core_functionality>

  <aesthetic_guidelines>
    <design_fusion>
      I'm combining:
      - COLORS: Forest canopy palette (deep greens, warm earth tones, amber accents)
      - TYPOGRAPHY: Space Grotesk for headers (geometric, modern) + DM Sans for body (clean, readable)
      - LAYOUT: JIRA-inspired information density with better whitespace
      - DETAILS: Subtle organic touches (rounded corners, soft shadows, natural color transitions)

      This creates a distinctive look that is professional and functional but avoids the typical
      AI-generated purple gradients, excessive rounded corners everywhere, and generic "modern" aesthetic.
    </design_fusion>

    <color_palette>
      <primary_colors>
        - Forest Green (primary): #1B4332 - main brand color, nav bar, primary buttons
        - Sage (secondary): #52796F - secondary buttons, highlights
        - Amber (accent): #D4A373 - CTAs, active states, links
        - Deep Teal: #2D6A4F - hover states, secondary emphasis
      </primary_colors>

      <background_colors>
        - Page Background: #FAF9F6 (warm off-white, not pure white)
        - Card Background: #FFFFFF
        - Sidebar Background: #F5F3EF
        - Hover Background: #F0EDE8
        - Selected Background: rgba(212, 163, 115, 0.15) (amber tint)
      </background_colors>

      <text_colors>
        - Primary Text: #2D3748 (rich charcoal, not pure black)
        - Secondary Text: #5A6578 (medium gray)
        - Tertiary Text: #8896A6 (light gray)
        - Link Text: #D4A373 (amber accent)
        - Inverse Text: #FFFFFF (on dark backgrounds)
      </text_colors>

      <status_colors>
        - Success/Done: #40916C (fresh green)
        - Warning/Due Soon: #E9C46A (warm amber)
        - Error/Overdue: #BC6C25 (terracotta)
        - Info/In Progress: #2196F3 (clear blue)
        - Neutral/To Do: #8896A6 (gray)
      </status_colors>

      <priority_colors>
        - Highest: #BC6C25 (terracotta)
        - High: #E9C46A (amber)
        - Medium: #40916C (green)
        - Low: #2196F3 (blue)
        - Lowest: #8896A6 (gray)
      </priority_colors>

      <issue_type_colors>
        - Epic: #9B59B6 (purple - visually distinct for epics)
        - Story: #40916C (green - growth, feature)
        - Bug: #BC6C25 (terracotta - attention)
        - Task: #2196F3 (blue - work item)
        - Sub-task: #8896A6 (gray - subordinate)
      </issue_type_colors>

      <dark_theme>
        - Page Background: #1A1F2E
        - Card Background: #242B3D
        - Sidebar Background: #151922
        - Border Color: #3D4556
        - Primary Text: #E8ECF4
        - Secondary Text: #9BA4B5
        - Accent colors stay similar but slightly adjusted for contrast
      </dark_theme>
    </color_palette>

    <typography>
      <font_families>
        - Headers: "Space Grotesk", system-ui, sans-serif
        - Body: "DM Sans", system-ui, sans-serif
        - Monospace: "JetBrains Mono", "SF Mono", monospace
      </font_families>

      <font_sizes>
        - Page title: 24px, font-weight 600
        - Section header: 18px, font-weight 600
        - Card title: 16px, font-weight 500
        - Body text: 14px, font-weight 400
        - Small text: 12px, font-weight 400
        - Label: 11px, font-weight 500, uppercase, letter-spacing 0.5px
      </font_sizes>

      <line_heights>
        - Tight: 1.2 (headers)
        - Normal: 1.5 (body)
        - Relaxed: 1.7 (descriptions, long text)
      </line_heights>
    </typography>

    <spacing>
      - Base unit: 4px
      - Standard spacing: 8px, 12px, 16px, 24px, 32px
      - Card padding: 16px
      - Section gap: 24px
      - Form field gap: 12px
      - Inline element gap: 8px
      - Page margin: 24px
    </spacing>

    <borders_and_shadows>
      <borders>
        - Default border: 1px solid #E5E1DB
        - Focus border: 2px solid #D4A373
        - Error border: 2px solid #BC6C25
        - Border radius (small): 4px (buttons, inputs)
        - Border radius (medium): 8px (cards, dropdowns)
        - Border radius (large): 12px (modals)
      </borders>

      <shadows>
        - Card shadow: 0 1px 3px rgba(0, 0, 0, 0.08)
        - Dropdown shadow: 0 4px 12px rgba(0, 0, 0, 0.12)
        - Modal shadow: 0 8px 24px rgba(0, 0, 0, 0.16)
        - Hover lift: 0 4px 8px rgba(0, 0, 0, 0.1)
      </shadows>
    </borders_and_shadows>

    <component_styling>
      <buttons>
        - Primary: bg #D4A373, text white, hover darken 10%
        - Secondary: bg white, border gray, text dark, hover bg gray-50
        - Ghost: bg transparent, text accent, hover bg accent/10
        - Danger: bg #BC6C25, text white
        - Disabled: opacity 0.5, cursor not-allowed
        - Height: 36px (default), 32px (small), 40px (large)
        - Padding: 12px 16px
        - Border radius: 6px
        - Font weight: 500
        - Transition: all 150ms ease
      </buttons>

      <inputs>
        - Height: 36px (single line)
        - Padding: 8px 12px
        - Border: 1px solid #E5E1DB
        - Border radius: 6px
        - Focus: border #D4A373, ring 2px #D4A373/20
        - Placeholder: color #8896A6
        - Background: white
      </inputs>

      <dropdowns>
        - Trigger: looks like input with chevron icon
        - Menu: white bg, shadow, max-height 300px with scroll
        - Item: padding 8px 12px, hover bg gray-50
        - Selected: checkmark icon, accent text color
        - Search input at top for long lists
        - Border radius: 8px
      </dropdowns>

      <cards>
        - Background: white
        - Border: 1px solid #E5E1DB (subtle)
        - Border radius: 8px
        - Padding: 16px
        - Shadow: card shadow (subtle)
        - Hover: lift shadow (for interactive cards)
      </cards>

      <badges>
        - Height: 20px
        - Padding: 4px 8px
        - Border radius: 10px (pill)
        - Font size: 11px
        - Font weight: 500
        - Priority/status badges use respective colors
        - Label badges use label color at 15% opacity for bg
      </badges>

      <avatars>
        - Sizes: 24px (small), 32px (medium), 40px (large)
        - Border radius: 50% (circle)
        - Border: 2px solid white (for overlap groups)
        - Initials: font-weight 600, uppercase
        - Background: user-assigned color or auto-generated
      </avatars>

      <modals>
        - Backdrop: rgba(0, 0, 0, 0.5)
        - Background: white
        - Border radius: 12px
        - Shadow: modal shadow
        - Padding: 24px
        - Max width: 500px (small), 680px (medium), 900px (large)
        - Animation: fade in + scale from 0.95 (200ms)
      </modals>

      <slide_panels>
        - Width: 680px
        - Background: white
        - Shadow: -4px 0 24px rgba(0, 0, 0, 0.1)
        - Animation: slide in from right (250ms ease-out)
        - Close: slide out (200ms ease-in)
      </slide_panels>
    </component_styling>

    <animations>
      <micro_interactions>
        - Button hover: scale 1.02, shadow increase (150ms)
        - Button click: scale 0.98 (100ms)
        - Card hover: lift effect, shadow increase (200ms)
        - Checkbox check: checkmark draws in (200ms)
        - Dropdown open: fade + slide down (150ms)
        - Toast notification: slide in from top (300ms)
      </micro_interactions>

      <page_transitions>
        - View switching: crossfade (200ms)
        - Panel slide in: translate X from 100% to 0 (250ms ease-out)
        - Modal open: opacity + scale (200ms)
        - Sidebar collapse: width transition (200ms)
      </page_transitions>

      <drag_and_drop>
        - Pick up: scale 1.02, shadow increase, slight rotation (100ms)
        - Dragging: reduced opacity 0.9
        - Drop target: border highlight, background tint
        - Drop: scale back, position snap (200ms spring)
        - Invalid drop: shake animation (300ms)
      </drag_and_drop>

      <loading_states>
        - Skeleton: shimmer animation on placeholder shapes
        - Spinner: rotating circle (1s infinite)
        - Progress bar: width transition (smooth)
      </loading_states>

      <orchestrated_entrance>
        - Page load: stagger card entrances (50ms delay each)
        - Board columns: slide up with stagger (100ms delay each)
        - Issue cards: fade in with slight upward motion
        - Hero section: title then content (300ms sequence)
      </orchestrated_entrance>
    </animations>

    <icons>
      - Icon library: Lucide React
      - Default size: 20px
      - Small size: 16px
      - Large size: 24px
      - Stroke width: 2px
      - Color: inherit from text or explicit
      - Issue type icons: custom colored circles with type initial or specific icons
        * Epic: lightning bolt
        * Story: bookmark
        * Bug: bug icon
        * Task: checkbox
        * Sub-task: checkbox smaller
    </icons>

    <accessibility>
      - Color contrast: WCAG AA minimum (4.5:1 for text)
      - Focus indicators: visible 2px ring on all interactive elements
      - Keyboard navigation: full app navigable via keyboard
      - Screen reader: ARIA labels on all controls
      - Motion: respect prefers-reduced-motion
      - Font scaling: works up to 200% zoom
    </accessibility>
  </aesthetic_guidelines>

  <advanced_functionality>
    <bulk_operations>
      - Select multiple issues (checkboxes or Cmd+click)
      - Select all visible
      - Bulk update: assignee, priority, labels, sprint, status
      - Bulk delete with confirmation
      - Clear selection button
      - Selection count indicator
    </bulk_operations>

    <quick_actions>
      - Inline editing: click to edit summary, click away to save
      - Quick status change: dropdown in card/row
      - Quick assign: avatar click to reassign
      - Quick add: + button in column headers
      - Keyboard shortcuts throughout
    </quick_actions>

    <smart_features>
      - Auto-generate issue key from project key + counter
      - Auto-set reporter to current user
      - Auto-focus summary field in create modal
      - Remember last used project in create modal
      - Remember view preferences (sort, filter, group)
      - Recent items in dropdowns
    </smart_features>

    <notifications>
      - Toast notifications for actions (issue created, saved, etc.)
      - Error toasts for failures
      - Undo action toasts (5 second window)
      - No external push notifications (local only)
    </notifications>

    <multi_user_simulation>
      - Create multiple users locally
      - Switch between users (simulates team)
      - Assign issues to different users
      - Filter by assignee
      - Note: All users share same browser storage
    </multi_user_simulation>
  </advanced_functionality>

  <final_integration_test>
    <test_scenario_1>
      <description>First-Time User: Create Project and First Issue</description>
      <steps>
        1. Open Canopy app (fresh state)
        2. See welcome screen with "Create your first project" CTA
        3. Click create project button
        4. Enter project name "My First Project", key "MFP", select color
        5. Save project
        6. Verify redirected to project board (empty state)
        7. Click "Create issue" or press C
        8. Fill in summary "Set up project structure"
        9. Set type to Task, priority to High
        10. Save issue
        11. Verify issue appears in "To Do" column as MFP-1
        12. Click issue card to open detail panel
        13. Add description with markdown formatting
        14. Verify description saves and displays correctly
      </steps>
    </test_scenario_1>

    <test_scenario_2>
      <description>Sprint Planning Workflow</description>
      <steps>
        1. Create project "Sprint Test" with key "SPR"
        2. Create 5 issues with different story points
        3. Navigate to Backlog view
        4. Verify all issues appear in backlog section
        5. Create new sprint "Sprint 1"
        6. Drag 3 issues into Sprint 1 section
        7. Verify story point total updates
        8. Click "Start Sprint" on Sprint 1
        9. Verify sprint status changes to active
        10. Navigate to Board view
        11. Verify only sprint issues appear on board
        12. Drag issue from "To Do" to "In Progress"
        13. Verify status updates in issue detail
        14. Complete all issues (move to Done)
        15. Click "Complete Sprint"
        16. Verify sprint completion dialog shows stats
      </steps>
    </test_scenario_2>

    <test_scenario_3>
      <description>Kanban Board Drag and Drop</description>
      <steps>
        1. Open project with active sprint
        2. Navigate to Board view
        3. Verify columns: To Do, In Progress, In Review, Done
        4. Create issue directly from board (+ in column header)
        5. Drag issue from To Do to In Progress
        6. Verify smooth drag animation
        7. Verify status change persists (refresh page)
        8. Set WIP limit of 2 on In Progress column
        9. Add third issue to In Progress
        10. Verify WIP limit warning appears
        11. Enable swimlanes by Assignee
        12. Verify issues grouped by assignee
        13. Drag issue to different swimlane (assigns to user)
        14. Disable swimlanes, verify flat view
      </steps>
    </test_scenario_3>

    <test_scenario_4>
      <description>Epic and Child Issue Management</description>
      <steps>
        1. Create Epic issue "User Authentication"
        2. Open epic detail panel
        3. Verify "Child issues" section exists
        4. Create Story "Login page UI"
        5. Link story to epic using Epic field
        6. Create Bug "Password reset broken"
        7. Link bug to epic
        8. Return to epic detail
        9. Verify child issues listed with progress
        10. Mark one child issue as Done
        11. Verify epic progress updates (33% if 1 of 3)
        12. Navigate to Roadmap view
        13. Verify epic appears as timeline bar
        14. Set due date on epic
        15. Verify timeline bar reflects dates
      </steps>
    </test_scenario_4>

    <test_scenario_5>
      <description>Search and Filter Functionality</description>
      <steps>
        1. Create 10 issues with varied attributes
        2. Add labels: "frontend", "backend", "urgent"
        3. Assign different priorities
        4. Press Cmd+K to open global search
        5. Type partial issue summary
        6. Verify matching issues appear
        7. Select issue from results
        8. Verify issue detail opens
        9. Navigate to Backlog
        10. Use quick filter to search "frontend"
        11. Verify only labeled issues shown
        12. Open advanced filter
        13. Enter query: priority = High AND labels = "urgent"
        14. Verify correct issues displayed
        15. Save filter as "High Priority Urgent"
        16. Access saved filter from sidebar/dropdown
      </steps>
    </test_scenario_5>

    <test_scenario_6>
      <description>Sub-task Workflow</description>
      <steps>
        1. Create Story "Implement checkout flow"
        2. Open story detail panel
        3. Add sub-task "Design checkout UI"
        4. Add sub-task "Implement payment integration"
        5. Add sub-task "Add order confirmation page"
        6. Verify sub-task progress shows 0/3
        7. Check off first sub-task
        8. Verify progress updates to 1/3
        9. Verify sub-task has its own issue key
        10. Click sub-task to expand inline or open detail
        11. Edit sub-task description
        12. Complete all sub-tasks
        13. Verify progress shows 3/3
        14. Parent story remains in original status
      </steps>
    </test_scenario_6>

    <test_scenario_7>
      <description>Board Column Customization</description>
      <steps>
        1. Navigate to Project Settings > Workflow
        2. Add new column "QA Testing" between In Review and Done
        3. Set WIP limit of 3 on new column
        4. Return to Board view
        5. Verify new column appears
        6. Drag issue into QA Testing column
        7. Verify status updates correctly
        8. Edit column name inline (click header)
        9. Rename to "QA"
        10. Verify name updates
        11. Delete column (move issues to Done first)
        12. Verify column removed from board
      </steps>
    </test_scenario_7>

    <test_scenario_8>
      <description>Comments and Activity Log</description>
      <steps>
        1. Open any issue detail panel
        2. Click Activity tab
        3. Verify creation activity logged
        4. Add comment "Starting work on this"
        5. Verify comment appears with timestamp
        6. Edit comment text
        7. Verify "edited" indicator appears
        8. Change issue status
        9. Verify status change logged in activity
        10. Change assignee
        11. Verify assignee change logged
        12. Add another comment with markdown formatting
        13. Verify markdown renders correctly
        14. Switch to History tab (if separate)
        15. Verify all changes listed chronologically
      </steps>
    </test_scenario_8>

    <test_scenario_9>
      <description>Reports and Dashboard</description>
      <steps>
        1. Complete a full sprint (create, start, complete issues, complete sprint)
        2. Navigate to Reports > Burndown Chart
        3. Select completed sprint
        4. Verify chart shows ideal vs actual line
        5. Hover on data points for details
        6. Navigate to Velocity Chart
        7. Verify sprint appears in velocity history
        8. Complete another sprint
        9. Verify velocity chart shows both sprints
        10. Navigate to Sprint Report
        11. Verify completed issues listed
        12. Verify commitment vs completion stats
        13. Navigate to dashboard (home)
        14. Verify recent activity shows sprint completion
      </steps>
    </test_scenario_9>

    <test_scenario_10>
      <description>Keyboard Navigation</description>
      <steps>
        1. Press ? to open keyboard shortcuts reference
        2. Verify shortcuts modal displays
        3. Press Escape to close
        4. Press C to create issue
        5. Fill in and submit with Cmd+Enter
        6. Press G then B to go to Board
        7. Use arrow keys to navigate cards
        8. Press Enter to open issue detail
        9. Press Escape to close panel
        10. Press M to assign issue to me
        11. Press / to focus filter input
        12. Press Cmd+[ to collapse sidebar
        13. Press Cmd+[ again to expand
        14. Verify all shortcuts work correctly
      </steps>
    </test_scenario_10>

    <test_scenario_11>
      <description>Data Export and Import</description>
      <steps>
        1. Create project with several issues, sprints, labels
        2. Navigate to Project Settings
        3. Click "Export Project Data"
        4. Verify JSON file downloads
        5. Open JSON and verify data structure
        6. Go to Settings > Data Management
        7. Click "Export All Data"
        8. Verify complete backup downloads
        9. Create new project for import test
        10. Use Import function with previously exported file
        11. Verify data imports correctly
        12. Test Clear All Data function (with confirmation)
        13. Verify app resets to fresh state
        14. Import backup to restore
      </steps>
    </test_scenario_11>

    <test_scenario_12>
      <description>Theme and Preference Persistence</description>
      <steps>
        1. Open User Settings
        2. Switch theme from Light to Dark
        3. Verify UI updates immediately
        4. Refresh page
        5. Verify dark theme persists
        6. Set default project preference
        7. Return to home, refresh
        8. Verify default project auto-loads
        9. Collapse sidebar, refresh
        10. Verify sidebar state persists
        11. Change date format preference
        12. Navigate to issues
        13. Verify dates display in new format
        14. Switch back to Light theme
        15. Verify complete theme change
      </steps>
    </test_scenario_12>
  </final_integration_test>

  <success_criteria>
    <functionality>
      - All CRUD operations work: projects, issues, sprints, labels, components
      - Drag and drop works smoothly on board and backlog
      - Sprint management: create, start, complete with proper state transitions
      - Search returns relevant results quickly (under 100ms)
      - Filters execute correctly with JQL-like syntax
      - Data persists correctly in DynamoDB via API
      - Export/import produces valid data and restores correctly
      - Keyboard shortcuts work throughout application
      - No data loss under normal operation
    </functionality>

    <user_experience>
      - Page loads fast (under 2 seconds initial, instant after)
      - Views switch instantly (under 200ms)
      - Drag and drop feels smooth and responsive
      - Issue creation is quick and intuitive
      - Navigation is clear and predictable
      - Empty states guide users to next actions
      - Error messages are helpful and actionable
      - Keyboard-only usage is fully supported
      - Mobile/tablet responsive (functional, not primary target)
    </user_experience>

    <technical_quality>
      - Clean, modular React component architecture
      - Efficient DynamoDB queries with proper GSI design
      - No memory leaks during extended use
      - Build output under 500KB gzipped (excluding charts)
      - Proper TypeScript types (if using TypeScript)
      - Consistent error handling
      - Loading states for all async operations
      - Optimistic UI updates where appropriate
    </technical_quality>

    <visual_design>
      - Forest canopy palette consistently applied
      - Typography hierarchy is clear and readable
      - Spacing is consistent (8px grid)
      - Animations are smooth at 60fps
      - Focus states visible for all interactive elements
      - Dark theme is fully polished (not an afterthought)
      - No visual bugs or alignment issues
      - Responsive layout works on different screen sizes
    </visual_design>

    <build>
      - `npm run build` produces clean static output in dist/
      - Output works when served from any static host
      - No CORS issues or external dependencies at runtime
      - Handles browser back/forward navigation correctly
      - SPA routing compatible (single index.html entry point)
    </build>
  </success_criteria>

  <build_output>
    <build_command>npm run build</build_command>
    <output_directory>dist/</output_directory>
    <contents>
      - index.html (entry point)
      - assets/ folder with hashed JS/CSS bundles
      - All assets have content hashes for cache busting
    </contents>
    <note>Deployment is handled separately via CI/CD - agent only builds the app</note>
  </build_output>

  <key_implementation_notes>
    <critical_paths>
      - Shared contract in shared/ is the foundation — write FIRST, never drift
      - Monorepo workspace setup so shared/ resolves correctly
      - DynamoDB single-table design and GSIs — get right before writing handlers
      - Lambda handlers import from @canopy/shared for validation — no duplicate types
      - Frontend API client typed against shared/endpoints.ts — no freestyle types
      - Drag and drop on board is core UX — must be smooth
      - Sprint state transitions — need clear rules
    </critical_paths>

    <recommended_implementation_order>
      CRITICAL: Follow these phases IN ORDER. Do NOT skip to frontend UI before Phase 1 and 2 are done.

      Phase 0: Monorepo Setup
      1. Root package.json with workspaces: ["shared", "backend", "frontend", "infrastructure", "e2e"]
      2. tsconfig.base.json with strict settings
      3. Scaffold all workspace directories with their package.json files
      4. Verify `npm install` resolves workspace references

      Phase 1: Shared Contract (DO FIRST — no other code before this)
      5. Write all Zod schemas in shared/src/schemas/ (common, project, issue, sprint, board, comment, search)
      6. Write shared/src/schemas/index.ts re-exporting everything
      7. Write shared/src/types.ts with z.infer<> types
      8. Write shared/src/endpoints.ts with the route map
      9. Write shared/src/index.ts re-exporting schemas, types, and endpoints
      10. Verify: `cd shared && npx tsc --noEmit` passes
      11. Commit: "feat: add shared API contract with Zod schemas"

      Phase 2a: Infrastructure (can overlap with 2b)
      12. CDK stack: DynamoDB table (single-table design with GSIs), Lambda, API Gateway HTTP API, S3 bucket, CloudFront
      13. CDK tests: snapshot + fine-grained assertion tests
      14. Verify: `cd infrastructure && npm test && npx cdk synth`
      15. Commit: "feat: add CDK infrastructure stack"

      Phase 2b: Backend
      16. Lambda handler router (index.ts) dispatching to handler modules
      17. DynamoDB client helpers (db.ts)
      18. Project handlers: import CreateProjectSchema from @canopy/shared, validate with .parse()
      19. Issue handlers: CRUD + bulk update, all validated via shared schemas
      20. Sprint handlers: create, start, complete with state machine
      21. Board, comment, search handlers
      22. Verify: all handlers compile, unit tests pass
      23. Commit: "feat: add Lambda handlers with shared schema validation"

      Phase 3: Frontend
      24. API client layer: typed fetch wrapper using endpoints from @canopy/shared
      25. React Query hooks wrapping the API client (useProjects, useIssues, useSprints, etc.)
      26. Basic routing structure (React Router)
      27. Global layout: header, sidebar, main content area
      28. Project CRUD and project selector
      29. Issue CRUD with basic fields
      30. Board view with columns and drag-and-drop
      31. Issue detail panel
      32. Backlog view with drag-and-drop
      33. Sprint management (create, start, complete)
      34. Sprint planning (drag to sprint)
      35. Labels and components management
      36. Epic management and issue linking
      37. Search and filtering (MiniSearch integration)
      38. JQL-like filter parser
      39. Reports: burndown chart, velocity chart
      40. Dashboard home page
      41. Commit after each major feature group

      Phase 4: Integration + Polish
      42. User preferences and theme switching
      43. Export/import functionality
      44. Keyboard shortcuts throughout
      45. Animations and polish
      46. Dark theme completion
      47. Performance optimization
      48. E2E tests against running frontend + API
      49. Final testing and bug fixes
    </recommended_implementation_order>

    <monorepo_structure>
      The generated-app/ directory MUST be structured as a monorepo with npm workspaces.
      The shared/ package is written FIRST (Phase 1) and both frontend/ and backend/ depend on it.

      ```
      generated-app/
      ├── package.json                # Workspace root: { "workspaces": ["shared", "backend", "frontend", "infrastructure", "e2e"] }
      ├── tsconfig.base.json          # Shared TS config (strict, ES2022)
      ├── shared/                     # Phase 1: API contract (write FIRST)
      │   ├── package.json            # { "name": "@canopy/shared", dependencies: { "zod": "..." } }
      │   ├── tsconfig.json           # extends ../tsconfig.base.json
      │   └── src/
      │       ├── schemas/
      │       │   ├── common.ts       # Enums, pagination, error schemas
      │       │   ├── project.ts      # Project CRUD schemas
      │       │   ├── issue.ts        # Issue CRUD schemas
      │       │   ├── sprint.ts       # Sprint CRUD schemas
      │       │   ├── board.ts        # Board schemas
      │       │   ├── comment.ts      # Comment schemas
      │       │   ├── search.ts       # Search schemas
      │       │   └── index.ts        # Re-exports all schemas
      │       ├── types.ts            # z.infer<> types — NEVER manually written
      │       ├── endpoints.ts        # Route map with typed request/response
      │       └── index.ts            # Re-exports everything
      ├── backend/                    # Phase 2b: Lambda handlers
      │   ├── package.json            # dependencies: { "@canopy/shared": "workspace:*" }
      │   ├── tsconfig.json
      │   └── src/
      │       ├── handlers/
      │       │   ├── projects.ts     # Imports schemas from @canopy/shared for validation
      │       │   ├── issues.ts
      │       │   ├── sprints.ts
      │       │   ├── boards.ts
      │       │   ├── comments.ts
      │       │   └── search.ts
      │       ├── lib/
      │       │   └── db.ts           # DynamoDB client + table helpers
      │       └── index.ts            # Lambda entry point (router)
      ├── frontend/                   # Phase 3: React/Vite app
      │   ├── package.json            # dependencies: { "@canopy/shared": "workspace:*" }
      │   ├── tsconfig.json
      │   ├── vite.config.ts
      │   └── src/
      │       ├── api/
      │       │   └── client.ts       # Typed fetch wrapper using endpoints from @canopy/shared
      │       ├── hooks/              # React Query hooks wrapping API client
      │       ├── components/         # UI components consuming typed hooks
      │       └── ...
      ├── infrastructure/             # Phase 2a: CDK stack
      │   ├── package.json
      │   ├── tsconfig.json
      │   ├── cdk.json
      │   ├── jest.config.js
      │   ├── lib/
      │   │   └── canopy-stack.ts     # API GW + Lambda + DynamoDB + S3/CF
      │   ├── test/
      │   │   └── canopy-stack.test.ts
      │   └── bin/
      │       └── canopy.ts           # CDK app entry point
      ├── e2e/                        # Phase 4: End-to-end tests
      │   ├── tests/
      │   │   ├── api.spec.ts
      │   │   └── app.spec.ts
      │   └── playwright.config.ts
      ├── claude-progress.txt
      └── tests.json
      ```

      IMPORTANT: The root package.json must define workspaces so that `@canopy/shared` resolves
      correctly when imported by frontend/ and backend/. Example:
      ```json
      {
        "name": "canopy",
        "private": true,
        "workspaces": ["shared", "backend", "frontend", "infrastructure", "e2e"]
      }
      ```
    </monorepo_structure>

    <filter_query_parsing>
      - Tokenize query string into tokens
      - Parse into AST (Abstract Syntax Tree)
      - Evaluate AST against issue objects
      - Handle: field comparisons, AND/OR/NOT, parentheses
      - Date parsing: relative dates (-7d, today) and absolute
      - Consider using a parsing library or write simple recursive descent parser
    </filter_query_parsing>

    <performance_considerations>
      - Use React Query for caching, background refetching, and optimistic updates
      - Paginate large lists if needed (board unlikely to need it)
      - Virtualize very long backlogs (react-window if >100 items)
      - Debounce search input (200ms)
      - Memoize expensive calculations (sprint velocity)
      - Lazy load heavy components (charts)
    </performance_considerations>

    <testing_strategy>
      - Unit tests: filter parser, date utilities, calculations
      - Component tests: key UI components with Testing Library
      - Integration tests: full workflows with Cypress or Playwright
      - Manual testing: each integration test scenario
      - Cross-browser: Chrome, Firefox, Safari, Edge
      - API integration: test data persistence via Lambda/DynamoDB
    </testing_strategy>

    <playwright_dev_server_requirement>
      CRITICAL: Before taking any Playwright screenshots:
      1. Start the dev server: `pnpm dev &` (runs in background)
      2. Wait for Vite to be ready - look for "VITE ready" or "Local: http://localhost:6174"
      3. Only THEN use Playwright to take screenshots of http://localhost:6174
      4. If Playwright fails to connect, check that the dev server is actually running

      The dev server MUST be running before Playwright can screenshot the app.
    </playwright_dev_server_requirement>

    <playwright_usage>
      Use Playwright CLI for browser automation and screenshots:

      1. Take screenshots: `mkdir -p screenshots/issue-$ISSUE_NUMBER && npx playwright screenshot http://localhost:6174 screenshots/issue-$ISSUE_NUMBER/<name>-<hash>.png`
      2. Read the screenshot file to view it: use the Read tool on the .png file
      3. For different viewports: `mkdir -p screenshots/issue-$ISSUE_NUMBER && npx playwright screenshot --viewport-size="1280,900" http://localhost:6174 screenshots/issue-$ISSUE_NUMBER/<name>-<hash>.png`
      4. For full-page screenshots: `mkdir -p screenshots/issue-$ISSUE_NUMBER && npx playwright screenshot --full-page http://localhost:6174 screenshots/issue-$ISSUE_NUMBER/<name>-<hash>.png`

      Screenshot naming:
      - Use descriptive kebab-case names that describe what the screenshot shows
      - Add a short unique hash (use `$(date +%s | tail -c 7)` or similar)
      - Screenshots are organized by issue: `screenshots/issue-$ISSUE_NUMBER/<name>-<hash>.png`
      - Examples: `screenshots/issue-87/homepage-initial-a1b2c3.png`, `screenshots/issue-87/counter-test-d4e5f6.png`
    </playwright_usage>
  </key_implementation_notes>

  <issue_type_definitions>
    <epic>
      - Large body of work spanning multiple sprints
      - Contains child issues (stories, tasks, bugs)
      - Has progress calculated from children
      - Displayed on Roadmap timeline
      - Can have due dates for timeline
      - Color-coded for visual identification
    </epic>

    <story>
      - User-facing feature or requirement
      - "As a user, I want X so that Y"
      - Can have sub-tasks
      - Estimated in story points
      - Links to parent epic
    </story>

    <task>
      - Technical work item
      - Development, infrastructure, etc.
      - Can have sub-tasks
      - Estimated in story points or time
      - Links to parent epic
    </task>

    <bug>
      - Defect or issue to fix
      - Often urgent/high priority
      - Can have sub-tasks
      - Links to parent epic
      - Red/terracotta color for visibility
    </bug>

    <subtask>
      - Breakdown of parent issue
      - Simple checkbox-style completion
      - Linked to parent (story, task, or bug)
      - No sub-tasks of sub-tasks
      - Contributes to parent progress
    </subtask>
  </issue_type_definitions>

  <workflow_states>
    <status_categories>
      - To Do: work has not started
      - In Progress: work is actively being done
      - Done: work is complete
    </status_categories>

    <default_statuses>
      - To Do (category: To Do)
      - In Progress (category: In Progress)
      - In Review (category: In Progress)
      - Done (category: Done)
    </default_statuses>

    <transitions>
      - By default, any status can transition to any other
      - Done category issues are considered resolved
      - Sprint completion checks Done category
      - Reports use categories for calculations
    </transitions>
  </workflow_states>

  <sample_data>
    <for_development>
      Create seed data function that generates:
      - 1-2 sample projects
      - 3-5 users (for assignee dropdown)
      - 10-15 issues per project with varied attributes
      - 2-3 sprints (past, current, future)
      - Several labels and components
      - Some epics with linked child issues
      - Activity log entries
      This helps during development and for demos.
    </for_development>
  </sample_data>

  <design_references>
    - JIRA's information density and workflows (functional inspiration)
    - Linear's clean, modern aesthetic (visual inspiration)
    - Notion's keyboard-first approach (interaction inspiration)
    - Forest/nature color palettes (color inspiration)
    - GitHub Projects' simplicity (complexity management)
    - Figma's collaboration feel (team features)
    - Avoiding: purple gradients, generic rounded everything, "AI app" look
  </design_references>

</project_specification>
